---
title: Trigger a routine through the API
url: https://platform.claude.com/docs/en/api/claude-code/routines-fire
description: Start a Claude Code routine session on demand by sending an authenticated POST request.
---

<Warning>
  This is an experimental API. Request and response shapes, rate limits, and token semantics might change.
</Warning>

[Claude Code](https://code.claude.com/docs) is Anthropic’s agentic coding tool. [Claude Code on the web](https://code.claude.com/docs/en/claude-code-on-the-web) runs Claude Code sessions on Anthropic-managed cloud infrastructure at claude.ai/code, and a [routine](https://code.claude.com/docs/en/routines) is a saved configuration there: a prompt, one or more repositories, and connectors, packaged so it can run unattended on a schedule, in response to GitHub events, or when called over HTTP.

This endpoint is the HTTP entry point. POSTing to it starts a new run of an existing routine and returns the resulting session ID and URL. Typical callers are alerting systems, CI pipelines, and internal tools that need to start a Claude Code session programmatically.

Calling this endpoint requires a claude.ai account on a Pro, Max, Ultra, Team, or Enterprise plan with [Claude Code on the web](https://code.claude.com/docs/en/claude-code-on-the-web) enabled. Authenticate with a per-routine bearer token created in the Claude Code web UI rather than Claude Platform credentials.

## Differences from the Claude Platform

The routine fire endpoint belongs to the Claude Code product surface, which differs from the Claude Platform APIs and SDKs in a few ways:

| Aspect | This endpoint | Claude Platform APIs |
| ----- | ----- | ----- |
| Authentication | `Authorization: Bearer` with a per-routine token (`sk-ant-oat01-...`) created at [claude.ai/code/routines](https://claude.ai/code/routines) | [Access token or Developer API key](https://platform.claude.com/docs/en/manage-claude/authentication), sent as `Authorization: Bearer` |
| Token scope | One routine only; no read access | Workspace or organization |
| SDK support | None | Available in all [client SDKs](https://platform.claude.com/docs/en/cli-sdks-libraries/overview) |
| Billing | Claude Code subscription usage on claude.ai | Claude Platform usage |
| Path namespace | `/v1/claude_code/...` | `/v1/...` |
| Stability | Experimental | Stable or standard beta |

## Before you start

To call this endpoint, you need:

1. A routine created at [claude.ai/code/routines](https://claude.ai/code/routines).
2. A bearer token generated for that routine: open the routine for editing, click **Add another trigger** under **Select a trigger**, choose **API**, then click **Generate token** in the modal window. The token is shown once and cannot be retrieved later.

See [Add an API trigger](https://code.claude.com/docs/en/routines#add-an-api-trigger) in the Claude Code documentation for the full setup walkthrough.

## Trigger a routine

```http
POST https://api.anthropic.com/v1/claude_code/routines/{routine_id}/fire
```

The Claude Code web UI provides the full URL alongside the token when you add an API trigger, so most integrations store both as secrets and call the endpoint directly. The following examples show a shell call and a GitHub Actions step that triggers the routine on CI failure.

```bash cURL
curl -X POST https://api.anthropic.com/v1/claude_code/routines/$ROUTINE_ID/fire \
  -H "Authorization: Bearer $ROUTINE_TOKEN" \
  -H "anthropic-version: 2026-10-21" \
  -H "Content-Type: application/json" \
  -d '{"text": "Sentry alert SEN-4521 fired in prod. Stack trace attached."}'
```

```yaml GitHub Actions
- if: failure()
  env:
    ROUTINE_FIRE_URL: ${{ secrets.ROUTINE_FIRE_URL }}
    ROUTINE_FIRE_TOKEN: ${{ secrets.ROUTINE_FIRE_TOKEN }}
  run: |
    curl -X POST "$ROUTINE_FIRE_URL" \
      -H "Authorization: Bearer $ROUTINE_FIRE_TOKEN" \
      -H "anthropic-version: 2026-10-21" \
      -H "Content-Type: application/json" \
      -d "{\"text\": \"CI failed: $GITHUB_WORKFLOW run $GITHUB_RUN_ID on $GITHUB_REF\"}"
```

The request returns once the session is created. It does not stream session output or wait for the session to complete.

### Headers

| Name | Required | Description |
| ----- | ----- | ----- |
| `Authorization` | Yes | `Bearer <token>`. The per-routine token created in the Claude Code web UI, prefixed `sk-ant-oat01-`. |
| `anthropic-version` | Yes | The [API version](https://platform.claude.com/docs/en/api/versioning), such as `2026-10-21`. The endpoint accepts every version from `2023-06-01` on and behaves the same in each. |
| `Content-Type` | When body is present | `application/json`. |

The endpoint accepts requests with and without an `anthropic-beta: experimental-cc-routine-2026-04-01` header.

### Path parameters

| Name | Type | Description |
| ----- | ----- | ----- |
| `routine_id` | string | The routine’s identifier. Despite the parameter name, the value is prefixed `trig_` rather than `routine_`. Included in the URL the modal window shows when you add an API trigger. |

### Request body

| Field | Type | Required | Description |
| ----- | ----- | ----- | ----- |
| `text` | string | No | Initial context for this run, such as an alert body, a failing log line, or a git diff. The value is freeform text and is not parsed; if you send JSON or another structured payload, the routine receives it as a literal string. Passed to the routine alongside its saved prompt. Maximum 65,536 characters. |

The body is optional. Unknown fields in the body are ignored.

### Response

A successful request returns `200 OK` with the new session details:

```json
{
  "type": "routine_fire",
  "claude_code_session_id": "session_01HJKLMNOPQRSTUVWXYZ",
  "claude_code_session_url": "https://claude.ai/code/session_01HJKLMNOPQRSTUVWXYZ"
}
```

| Field | Type | Description |
| ----- | ----- | ----- |
| `type` | string | Always `routine_fire`. |
| `claude_code_session_id` | string | The ID of the Claude Code session created for this run. |
| `claude_code_session_url` | string | A link to the session on claude.ai. Open it in a browser to watch the run, review changes, or continue the conversation. |

### Errors

Errors use the standard Anthropic [error envelope](https://platform.claude.com/docs/en/api/errors):

```json
{
  "type": "error",
  "error": {
    "type": "not_found_error",
    "message": "<string>"
  }
}
```

| HTTP status | Error type | Cause |
| ----- | ----- | ----- |
| 400 | `invalid_request_error` | Missing or unsupported `anthropic-version` header, `text` exceeds 65,536 characters, or the routine is paused (see [Edit and control routines](https://code.claude.com/docs/en/routines#edit-and-control-routines)). |
| 401 | `authentication_error` | No bearer token in the `Authorization` header, or the token does not match this routine. |
| 403 | `permission_error` | The account or organization does not have access to this endpoint. |
| 404 | `not_found_error` | The routine does not exist. |
| 429 | `rate_limit_error` | An hourly fire limit for the routine or the account has been reached. The response includes a `Retry-After` header indicating when the window resets. |
| 500 | `api_error` | An unexpected server error. Retry with exponential backoff; if the error persists, contact support with the request ID. |
| 503 | `overloaded_error` | The service is temporarily overloaded. Retry after a short delay. The Claude Platform returns 529 for this error type; this endpoint returns 503. |

## Authentication

The bearer token is scoped to a single routine. A compromised token can only trigger that routine; it grants no read access, no access to other routines, and no access to account data.

Generate and revoke tokens from the routine’s API trigger settings at [claude.ai/code/routines](https://claude.ai/code/routines). There is no public API for token management. Generating a new token revokes the previous one.

## Idempotency

Each successful request creates a new session. There is no idempotency key. If a webhook caller retries, the endpoint creates multiple sessions.

## Rate limits

API fires are limited per hour: each routine accepts up to 30 fires per hour (shared across API fires, the **Run now** button in the web UI, and one-shot re-arms), and each account can make up to 100 API fires per hour across all routines. The resulting sessions draw down the same Claude Code subscription usage as interactive sessions. When a limit is reached, the endpoint returns `429 rate_limit_error` with a `Retry-After` header.

To learn how routine usage interacts with subscription limits and extra usage billing, see [Usage and limits](https://code.claude.com/docs/en/routines#usage-and-limits) in the Claude Code documentation.

## SDK support

This endpoint is not in the SDK. Its token model differs from Claude Platform authentication, and typical callers such as CI jobs and alerting webhooks send the request directly.

## See also

* [Automate work with routines](https://code.claude.com/docs/en/routines) in the Claude Code documentation
* [Claude API errors](https://platform.claude.com/docs/en/api/errors)
